---
name: verify
description: Build and drive the copilot-kit-ag-ui demo to verify changes end-to-end.
---

# Verifying changes to this demo

Build and drive the real server. `npm run typecheck` is CI's job, not evidence.

## Without Anthropic credentials or provisioned agents

The server boots and serves everything except a live agent turn with stub IDs:

```sh
npm install && npm run build
ANTHROPIC_API_KEY=sk-ant-test ANTHROPIC_ENVIRONMENT_ID=env_x \
  ANTHROPIC_AGENT_ID=agent_x ANTHROPIC_AGENT_VERSION=1 PORT=8799 npm start
```

Probes that exercise the wiring:

- `GET :8799/` returns the built `web/dist/index.html` (there is no SPA catch-all, so unknown paths 404).
- `GET :8799/api/copilotkit/info` lists the registered agents, confirming agent id and class registration without an API call.
- `POST :8799/api/copilotkit/agent/financial-assistant/run` with an AG-UI body (`{"threadId":"t1","runId":"r1","messages":[{"id":"m1","role":"user","content":"hi"}],"state":{},"tools":[],"context":[],"forwardedProps":{}}`) reaches the AG-UI adapter and fails with a 401 from Anthropic. That 401 in the SSE `RUN_ERROR` proves the full route-to-SDK path.
- CORS: send `OPTIONS` with an `Origin` header. With `ALLOWED_ORIGINS` set, allowed origins get `Access-Control-Allow-Origin` echoed and others get none.
- `VITE_COPILOT_RUNTIME_URL=... npm run build` then grep `web/dist/assets` for the URL to confirm build-time baking.

## With real credentials

`ant apply agents environments` once, `npm run dev`, open http://localhost:5173, send a prompt that triggers a visual tool ("show me a growth projection for $500/month at 7%") and confirm the chart renders inline.

## Gotchas

- Boot requires agent identity: either `claude-lock.json` (from `ant apply agents environments`) or the three `ANTHROPIC_*` ID env vars. Missing both is a deliberate boot failure.
- Static serving only activates when `web/dist` exists, so run `npm run build` before `npm start` probes.
