# CLAUDE.md

A finance assistant chat app wiring a Claude Managed Agent to CopilotKit's self-hosted runtime over the AG-UI protocol. This file is the technical map: architecture, where the code is, design notes, and how to walk a user through setup.

## Architecture

```
browser (Vite + React)               server (Express)                   Anthropic
┌────────────────────┐  runtime API  ┌─────────────────┐  user.message  ┌──────────────────┐
│ CopilotKitProvider │ ────────────▶ │ CopilotSse-     │ ─────────────▶ │ Managed Agents   │
│  └─ CopilotChat    │               │  Runtime        │                │  session         │
│                    │  AG-UI events │  └─ ManagedAgents│  SSE w/ live  │  └─ financial-   │
│                    │ ◀──────────── │     Agent       │ ◀───────────── │     assistant    │
└────────────────────┘               └─────────────────┘   previews     └──────────────────┘
```

Four pieces:

1. **A Claude Managed Agent.** One `financial-assistant` agent on `claude-fable-5` with the built-in toolset (bash, files, web search), so it can pull current rates and run real calculations in its own workspace. Anthropic hosts the agent loop and the container. Sessions keep the conversation state server-side, so each run only sends the newest user message.
2. **The upstream AG-UI adapter.** [`@ag-ui/claude-managed-agents`](https://www.npmjs.com/package/@ag-ui/claude-managed-agents) does the whole Managed Agents ↔ AG-UI translation: one AG-UI thread per managed session, live text previews via event delta streaming, tool activity as `TOOL_CALL_*` events, thinking as `REASONING_*` events, interrupts on disconnect, and a per-turn time cap. This repo contains no bridge code of its own.
3. **CopilotKit for the UI.** The adapter's `ManagedAgentsAgent` is a plain AG-UI `AbstractAgent`, registered in a self-hosted `CopilotSseRuntime` and rendered with the stock `CopilotChat` component. No custom chat code.
4. **Generative UI.** Four visual tools (payoff timeline, growth projection, budget breakdown, scenario comparison) are passed to the adapter as `backendTools`; it registers them on each session, streams every call to the browser as `TOOL_CALL_*` events, and posts the handler's ack back so the turn keeps flowing. CopilotKit's `useRenderTool` mounts an interactive React component inline in the chat, with sliders that recompute the charts client-side.

## Where the interesting code is

| File | What it shows |
| --- | --- |
| `agents/financial-assistant.md`, `environments/financial-assistant.yaml` | The agent (frontmatter is the configuration, prose is the system prompt) and its container, as files for `ant apply` |
| `server/src/resources.ts` | `loadAgentIds()`: the agent (with version) and environment from `claude-lock.json`, or from `ANTHROPIC_ENVIRONMENT_ID`/`ANTHROPIC_AGENT_ID`/`ANTHROPIC_AGENT_VERSION` when the lockfile is absent |
| `server/src/index.ts` | The whole integration: a `ManagedAgentsAgent` in a self-hosted `CopilotSseRuntime` on Express, CORS from `ALLOWED_ORIGINS`, static serving of `web/dist` when built |
| `server/src/vizTools.ts` | The generative-UI tool contracts the agent sees, as the adapter's `backendTools` |
| `web/src/viz/renderers.tsx` | `useRenderTool` registrations mapping tool calls to React components |
| `web/src/viz/` | The interactive visuals: SVG charts, sliders, client-side finance math |
| `web/src/App.tsx` | The frontend: `CopilotKitProvider` + `CopilotChat` + viz renderers |

## Commands

- `npm install`, then `ant apply --yes agents environments` once (ant 2.0 or later; `--yes` because you have no terminal for its confirmation prompt), then `npm run dev` (server on :8787, web on :5173). After editing `agents/financial-assistant.md`, a bare `ant apply --yes` publishes the new version; restart the server to pin it.
- `npm run build` builds the frontend to `web/dist`. `npm start` runs the server without watch and serves `web/dist` if present.
- `npm run typecheck` covers both workspaces. There are no tests. Verify changes by running the app.

## Design notes

- `package.json` pins one `rxjs` version via `overrides` so the whole workspace shares a single copy: the AG-UI client and the CopilotKit runtime exchange RxJS observables, and two copies in the tree can break `instanceof` checks.
- The visual tools are render-only: their result is the rendering itself, so each `backendTools` handler ignores its input and returns a "rendered to the user" ack. The agent supplies starting numbers, and the sliders recompute everything client-side without another agent turn.
- The visual tools live only in `server/src/vizTools.ts` — `agents/financial-assistant.md` does not put them on the agent. The adapter registers them on each session as tool overrides (merged with the agent's own toolset), so changing a tool contract never requires re-provisioning.
- The adapter also emits `TOOL_CALL_*` events for built-in tool use (web_search, bash, file ops). The wildcard `useRenderTool` registration in `web/src/viz/renderers.tsx` renders each as a compact expandable activity row (`ToolActivity`).
- CopilotKit's runtime delivers tool args in version-dependent shapes: a typed object, an object with every number stringified, or one whose nested arrays arrive as JSON strings. `web/src/viz/renderers.tsx` normalizes the structure and parses args through coercing zod schemas before mounting a component — blind-spreading `props.parameters` breaks silently when the wire format shifts.
- The agent's system prompt tells it to call visual tools directly, never from inside repl scripts: a repl-wrapped custom tool call parks the session on the repl call itself, a state the adapter (0.0.1) reads as unanswerable and interrupts. Drop that prompt line once the adapter handles repl suspension.
- The thread-to-session store is the adapter's bounded in-memory default, wrapped in `index.ts` only to log each new session's Console trace URL. A server restart starts fresh sessions, and old ones are not deleted. Fine for a demo, not for production; the adapter accepts a persistent `sessionStore` when it matters.

## Walking a user through setup

When the user asks to be walked through setting up this demo, go step by step, run the commands for them where possible, and check each result before moving on:

1. **Node version.** `node --version` must be 22 or newer.
2. **Credentials.** Either `ANTHROPIC_API_KEY` is set or an `ant auth login` profile exists. The account needs the Managed Agents beta, and `claude-fable-5` needs 30-day data retention on the org (not available under zero data retention).
3. **Install.** `npm install` from this directory (it is an npm workspace root).
4. **Provision.** `ant apply --yes agents environments`. This creates the cloud environment and the agent from `environments/` and `agents/` and writes their IDs to `claude-lock.json`. Re-running changes nothing until a file changes. It needs `ant auth login` or an exported `ANTHROPIC_API_KEY`; it does not read `.env`. If it prints `refusing to apply`, a resource was changed or archived in the Console: show the user the reason before reaching for `--force`.
5. **Run.** `npm run dev`, then open http://localhost:5173 and suggest a first prompt, for example: "If I invest $500/month at a 7% annual return, what will I have in 20 years?" Point out the Console trace URL the server logs per session.

Common failures:

- `No agent configured` at server boot: `ant apply agents environments` has not run in this directory (no `claude-lock.json` here), and the three `ANTHROPIC_*` ID env vars are not set.
- 403/404 from `ant apply`: the org lacks Managed Agents beta access, or the model is unavailable under the org's data retention policy. A 409 on the environment means `quickstart-copilot-kit-financial-assistant-env` already exists in the workspace: change `name` in `environments/financial-assistant.yaml`.
- `instanceof` errors mentioning Observable: duplicate `rxjs` copies. Reinstall from the workspace root so the `overrides` pin applies.
- Port conflicts: set `PORT` for the server, and in dev also update the proxy target in `web/vite.config.ts`, which points at :8787. Vite picks the next free port on its own, but then the printed URL changes.
- Chat errors in the browser with a healthy web server: check the server logs on :8787. The Vite dev proxy forwards `/api/copilotkit` there.
