# Finance assistant: Claude Managed Agents × CopilotKit

A chat app where a Claude Managed Agent acts as a personal finance assistant. Anthropic hosts the agent loop and its container, CopilotKit renders the chat, and replies stream token by token. When the agent wants to show numbers, it renders interactive charts (payoff timelines, growth projections, budget breakdowns, scenario comparisons) inline in the conversation.

The fastest way to get running, from this directory:

```sh
claude "walk me through setting up this demo"
```

Claude Code reads this project's [CLAUDE.md](CLAUDE.md) and walks you through prerequisites, provisioning, and the first conversation. Prefer to do it by hand? Read on.

## Prerequisites

- Node 22 or newer.
- The [`ant` CLI](https://platform.claude.com/docs/en/cli-sdks-libraries/cli/quickstart) 2.0 or later (`brew install anthropics/tap/ant`), which provisions the agent.
- Anthropic API credentials with the Managed Agents beta: either `ANTHROPIC_API_KEY` exported in your shell or an `ant auth login` profile. The SDK and the CLI find both on their own.
- An org with 30-day data retention. `claude-fable-5` is not available under zero data retention.

## Commands

```sh
npm install                     # install all workspaces
ant apply agents environments   # one time: creates the environment + agent, records their IDs in claude-lock.json
npm run dev                     # dev servers: runtime on :8787, web app on :5173
```

Open http://localhost:5173 and ask:

> If I invest $500/month at a 7% annual return, what will I have in 20 years?

Follow-ups work naturally: each chat thread maps to one managed session, so the agent remembers the conversation. The server logs a Console trace URL per session so you can watch the raw agent activity side by side.

The other commands:

```sh
npm run build              # build the frontend to web/dist
npm start                  # production server: API + built frontend on one port
npm run typecheck          # typecheck both workspaces
ant apply                  # after editing agents/ or environments/: publish the change
```

[`ant apply`](https://platform.claude.com/docs/en/cli-sdks-libraries/cli/apply) creates two persistent resources from files: the agent from [`agents/financial-assistant.md`](agents/financial-assistant.md), whose frontmatter is the configuration and whose prose is the system prompt, and its container from [`environments/financial-assistant.yaml`](environments/financial-assistant.yaml). It records their IDs, and the agent's version, in `claude-lock.json`, which the server reads at boot. Agents are created once and referenced by ID on every session, so you only run it again to change the agent's definition: edit the file, run a bare `ant apply` (it reconciles every file the lockfile tracks and publishes a new version of the same agent), and restart the server, which pins sessions to the lockfile's version. This repository ignores `claude-lock.json`, since every reader creates their own resources. In a project of your own, commit it.

## Security posture

The chat endpoint has no auth, so setup provisions the agent for a small blast radius:

- The environment's container has no outbound network (`networking: limited` with an empty `allowed_hosts`). Bash and files still work for calculations. Add hosts to `allowed_hosts` in `environments/financial-assistant.yaml` if your agent needs to reach specific APIs.
- `web_fetch` is disabled. Fetching arbitrary URLs is the classic path for injected instructions to reach the model, and the tool has no domain allowlist. `web_search` stays on for current rates and limits.
- The deployed runtime spends your API credits on every message. Set `ALLOWED_ORIGINS`, keep the URL private, or put auth in front before sharing it.

## Configuration

Everything is environment variables. Copy `.env.example` to `.env` for local overrides.

| Variable | Where | Default | What it does |
| --- | --- | --- | --- |
| `ANTHROPIC_API_KEY` | server | `ant auth login` profile | API credentials |
| `ANTHROPIC_ENVIRONMENT_ID` | server | read from `claude-lock.json` | Environment ID for platforms without a persistent disk |
| `ANTHROPIC_AGENT_ID` | server | read from `claude-lock.json` | Agent ID, set together with the other two |
| `ANTHROPIC_AGENT_VERSION` | server | read from `claude-lock.json` | Agent version (integer) |
| `PORT` | server | `8787` | Runtime port |
| `ALLOWED_ORIGINS` | server | allow all | Comma-separated CORS origins |
| `VITE_COPILOT_RUNTIME_URL` | web build | `/api/copilotkit` | Runtime URL when the frontend is hosted separately |

The server prints the agent ID, version, and environment ID at startup, and they are in `claude-lock.json`, ready to paste into a deployment platform's env config. They count only when the lockfile is absent, and setting only some of them is a boot error.

## Deployment

The app is two pieces: a static frontend (`web/dist`) and a Node server that streams SSE. Deploy them together or apart.

**Single process** (Railway, Render, Fly.io, a VPS, any Docker host):

```sh
npm install && npm run build && npm start
```

One port serves both the API and the built frontend. Set `ANTHROPIC_API_KEY` and the three agent ID variables.

**Split** (frontend on Vercel, Netlify, or Cloudflare Pages, server on any Node host):

1. Build the frontend with `VITE_COPILOT_RUNTIME_URL` pointing at your server's `/api/copilotkit` and deploy `web/dist` as a static site.
2. Run the server with `ALLOWED_ORIGINS` set to the frontend's origin.

Platform notes:

- A single agent turn can run for minutes (the agent runs bash and web searches in its workspace) and the reply streams over SSE. On serverless platforms, raise the function's max duration. The server caps each turn at 5 minutes. Platforms that buffer responses or cap requests at a few seconds can host the frontend, not the runtime.
- The server keeps the thread-to-session map in memory. Every restart or serverless cold start starts fresh sessions. Fine for a demo, not for production.
- Cloudflare Workers does not run this Express server. Host the frontend on Cloudflare Pages and the server on a Node platform.
- The deployed runtime endpoint has no auth and every message spends your API credits. See [Security posture](#security-posture).

## Architecture

The Managed Agents ↔ AG-UI translation is the upstream [`@ag-ui/claude-managed-agents`](https://www.npmjs.com/package/@ag-ui/claude-managed-agents) package: one AG-UI thread per managed session, token streaming, tool activity, interrupts, and turn time caps all live there. This repo wires that adapter into a self-hosted CopilotKit runtime and renders the visual tools.

See [CLAUDE.md](CLAUDE.md) for the architecture diagram, a map of where the interesting code is, and the design notes.
